# Open and sign in to the Claude Science desktop app
Source: https://claude.com/docs/claude-science/get-started

Open the Claude Science desktop app, sign in, and see where your files are kept on macOS, Windows, and Linux.

> [!WARNING]
>
> **The Claude Science desktop app has closed. Claude Science is now in Claude.** This page is about the old app and is kept for reference. See the [current Claude Science docs](/docs/claude-science-in-claude/overview).
>
> Access to the standalone app ended on December 16, 2026 (January 8, 2027 for Enterprise). **Your saved work isn't deleted when access ends.** Add it to Claude at [claude.ai/move-claude-science](https://claude.ai/move-claude-science), or see the [migration FAQ](/docs/claude-science/migration-faq#get-your-work-after-app-access-ends).

Open the Claude Science desktop app on your computer, and sign in with your Claude account. These steps are for a computer where the app is already installed. The app is no longer offered for download (see [Reinstalling and new computers](/docs/claude-science/update-claude-science#reinstalling-and-new-computers)). See [Requirements](/docs/claude-science/overview#requirements) for which accounts can sign in to the Claude Science desktop app. For what each plan includes and how usage works, see [Plans and usage](/docs/claude-science/overview#plans-and-usage). If you're moving your work to Claude, see [Migration FAQ](/docs/claude-science/migration-faq).

## Open the app

If you've used the Claude Science desktop app before, sign in with the same Claude account.

> [tab] macOS
>
> On a Mac where the Claude Science desktop app is installed, open **Claude Science** from the Dock or the **Applications** folder. On first launch, the app sets up its runtime and starter Python and R environments, which takes a few minutes, then opens a new tab in your default browser. If no browser tab appears, click **Claude Science** in the Dock.
>
> **Updates.** Installing an update from inside Claude Science can switch it from a browser tab to its own window. See [Claude Science in its own window on macOS](/docs/claude-science/mac-app-window).
>
> * **If it opens in a browser tab**: Claude Science checks for updates in the background and shows **Update available** when one is ready. Choose **Restart to update** to install it.
> * **If it opens in its own window**: Claude Science downloads updates by itself and installs them when you quit. To check for an update right away, choose **Claude Science > Check for App Updates…** in the menu bar.

> [tab] Windows
>
> On a computer where the Claude Science desktop app is installed, open **Claude Science** from the Start menu or the desktop. On first launch, Claude Science sets up the sandbox and downloads its app window engine (about 150 MB) from `downloads.claude.ai` before the window appears, so the first start takes longer than later ones, and a notice shows progress. The starter Python and R environments keep setting up in the background for several minutes after the window opens.
>
> **One-time Windows permission.** If Claude Science asks for one-time permission from Windows so that cells can run git and Command Prompt scripts and PowerShell can change folders, **Yes** lets Windows ask for approval (an administrator's password if you aren't one) and **No** leaves those features off. Python and R cells work either way, and the **Ask Windows now** button under **Settings** > **Permissions** grants the permission later.
>
> **Notification-area icon.** Closing the window leaves Claude Science running, with an icon in the notification area of the taskbar. Click the icon to reopen the window, or choose **Quit Claude Science** from the icon's menu to stop the app.
>
> **Updates.** Claude Science checks for updates in the background and shows **Update available** when one is ready; choose **Restart to update** to install it. Administrators who distribute the app themselves can turn the background check off with `auto_update = false` under `[update]` in `config.toml` (see [Manage Claude Science on devices](/docs/claude-science/manage-on-devices#deploy-configuration-with-device-management)).
>
> **Uninstall.** To remove the app, follow the Windows steps in [If you want to remove the app](#if-you-want-to-remove-the-app).
>
> **Corporate networks.** Claude Science follows the proxy configured in Windows proxy settings and trusts corporate root certificates installed for the whole computer, so most managed PCs need no Claude Science configuration. See [Use Claude Science on a corporate network](/docs/claude-science/corporate-networks).
>
> **Differences on Windows:**
>
> * Claude runs shell commands with PowerShell. Command Prompt scripts, git inside cells, and folder changes in PowerShell need the one-time Windows permission.
> * Only folders on local NTFS or ReFS drives can be granted, not network shares, mapped network drives, FAT or exFAT drives (many USB sticks and memory cards), or a whole drive such as `D:\`. Copy such files to a local folder or attach them in the chat.
> * [Custom connectors](/docs/claude-science/custom-connectors) that run a local command start with `npx`, `node`, `python`, or the full path of a program. Connectors launched through `npm` or a `.cmd`, `.bat`, or `.ps1` file aren't supported.
> * The **Model endpoints** section of **Settings** > **Compute** (NVIDIA BioNeMo NIM) isn't available.
>
> **Linux version under WSL.** To use Claude Science from a Linux environment on your Windows computer, run the Linux command-line version under Windows Subsystem for Linux (WSL 2, not WSL 1) with Ubuntu 24.04 or later. The Windows app itself doesn't need WSL. Inside the Ubuntu terminal, where the Linux version is already installed, start Claude Science with `claude-science serve --port 8765 --no-browser` and open the printed link, which starts with `http://127.0.0.1:8765`, in a Windows browser. Projects you create there stay in WSL, and the Windows app keeps its own.
>
> If Claude Science under WSL shows one of these errors or problems, use the matching fix:
>
> * `daemon already running`: Claude Science is already running. Run `claude-science url` to print a fresh link, and open it in a Windows browser.
> * `port 8765 is already in use`: another program, or another copy of Claude Science, has that port. Start with a different one, for example `--port 8080`.
> * The link stops working: check that Claude Science is still running with `claude-science status`. If it's still running, run `claude-science url` for a fresh link and open it in a Windows browser. Claude Science stops when WSL shuts down, for example after `wsl --shutdown`. Start it again by running `claude-science serve --port 8765 --no-browser` in the Ubuntu terminal.
> * An SSH host can't be added: under WSL, Claude Science reads the SSH settings in Ubuntu's `~/.ssh`, not the ones in Windows. Copy the host's entry from `C:\Users\<you>\.ssh\config`, and its key file, into Ubuntu's `~/.ssh` folder, then run `chmod 600` on them.
> * `The database is on /mnt/*`: Claude Science's data folder is on a Windows drive, which it can't use under WSL. If that folder has work you need, don't move it or remove the database, even if the message says to. If you use Claude Science in Windows too, quit it from its notification-area icon. Before you start Claude Science again, copy the whole folder somewhere safe, and contact [Claude support](https://support.claude.com/en/articles/9015913-how-to-get-support). To start without that work, change the `data_dir` line of [config.toml](/docs/claude-science/configuration-file-reference), or the `--data-dir` you use, to a folder in your Ubuntu home folder, such as the default `~/.claude-science`. The old folder stays as it is. If you use a folder other than the default, choose a new, empty one, because Claude Science can delete files in that folder that it didn't create.
> * Claude Science opens without your work after you moved its data folder to `~/.claude-science`: the folder went inside `~/.claude-science` and kept its name. Don't move it again, and contact [Claude support](https://support.claude.com/en/articles/9015913-how-to-get-support).

> [tab] Linux
>
> Install the sandbox dependencies. The sandbox needs bubblewrap 0.8.0 or later and socat, and installing them for the whole system takes administrator (root or `sudo`) access. Claude Science runs them from system folders such as `/usr/bin` and `/usr/local/bin` and doesn't search your PATH. If you don't have administrator access, ask your system administrator to install them, or [approve a copy of your own](/docs/claude-science/run-on-remote-linux-server#approve-your-own-copy-of-bubblewrap-or-socat), such as one from conda.
>
> * Ubuntu or Debian: `sudo apt-get update && sudo apt-get install -y curl bubblewrap socat`
> * Fedora or RHEL: `sudo dnf install -y curl bubblewrap socat`
> * Arch: `sudo pacman -S curl bubblewrap socat`
>
> Ubuntu 24.04's repositories carry a new enough bubblewrap and Ubuntu 22.04's don't; on any distribution, confirm with `/usr/bin/bwrap --version` that the installed version is 0.8.0 or later before you start Claude Science.
>
> Where the Linux version is already installed, start it:
>
> ```bash theme={null}
> claude-science serve
> ```
>
> First launch prints a local URL right away, then continues setting up its starter Python and R environments. To run Claude Science on a remote server and use it from your computer, see [Run on a remote Linux server](/docs/claude-science/run-on-remote-linux-server).

To update Claude Science later, or when it asks you to update, see [Update Claude Science](/docs/claude-science/update-claude-science).

> [!NOTE]
>
> The Claude Science desktop app is a local application, not a website, so it has no public URL. On Windows it opens in its own window, and on Linux it opens in a browser tab. On a Mac it opens in a browser tab, or in its own window once an update has switched it over (see [Claude Science in its own window on macOS](/docs/claude-science/mac-app-window)). Open it from the application itself: Claude Science in Applications or the Dock on macOS, the Start menu on Windows, or the `claude-science` command on Linux. On a remote server, the sign-in link reaches your browser through an SSH tunnel; see [Run on a remote Linux server](/docs/claude-science/run-on-remote-linux-server).

## Sign in and complete setup

When the app opens, sign in with your Claude account. If Claude Science opens in its own window, on Windows or on a Mac, click the **Sign in on the web** button and confirm with **Continue**. Claude Science then opens claude.ai in your default browser. Once you approve the sign-in there, Claude Science continues in its own window. No API key is required.

In a browser tab or in the Windows app, if you approve the sign-in in your browser but Claude Science doesn't continue (for example, on a remote server when the sign-in can't return through the SSH tunnel), sign in with a code instead:

1. Go back to the Claude Science sign-in screen and select **Paste code instead**, then **Open on web**.
2. Approve access in the browser, then copy the whole code the page shows.
3. Paste the code into Claude Science. If the sign-in doesn't continue on its own, select **Continue**.

After sign-in, a setup wizard walks you through enabling connectors and skills, setting which websites Claude can access, and choosing whether memory is on. You can change these at any time in Settings.

> [!NOTE]
>
> Claude Science keeps your data in a single folder in your home directory: `~/.claude-science` on macOS and Linux, and `%USERPROFILE%\.claude-science` on Windows. On Linux, the `claude-science` command itself installs to `~/.local/bin`, and on Windows the app installs to `%LOCALAPPDATA%\Programs\ClaudeScience` and adds that folder to your user PATH. Beyond that, it doesn't modify your existing conda installation, R libraries, or shell configuration. To remove Claude Science, see [If you want to remove the app](#if-you-want-to-remove-the-app).

## If you want to remove the app

Before you uninstall, know that the app is no longer offered for download, including to install it again (see [Reinstalling and new computers](/docs/claude-science/update-claude-science#reinstalling-and-new-computers)).

Uninstalling removes the application and keeps your data folder. Your projects, artifacts, and conversation history stay on your computer until you delete that folder. On Windows, `claude-science uninstall --purge` can also delete them.

> [!WARNING]
>
> Deleting the data folder (`~/.claude-science`, or `%USERPROFILE%\.claude-science` on Windows) removes all your projects, artifacts, conversation history, environments, and settings, and signs you out. Deleting it also removes the work you could add to Claude, so add it first at [claude.ai/move-claude-science](https://claude.ai/move-claude-science). The app can't get its folder back from your Claude account, so also copy any other files you want to keep before you delete the folder. Use **Download** on an artifact, or copy the project's folder from inside the data folder. Conversations aren't in a project's folder. To save one as a JSON file, see [Download your work](/docs/claude-science/artifacts#download-your-work). To keep them all in the app, don't delete the data folder or the folder shown under **Settings > Storage > Data location**.
>
> Before you uninstall, check where your data is under **Settings > Storage > Data location**. If it shows a folder other than the default, the default folder still holds your environments and your sign-in, and it can also hold projects from before that location was set. To remove all your data:
>
> * The folder that **Data location** shows holds your current projects. Move anything else you stored there yourself out of it, then delete that folder.
> * Delete the default folder (`~/.claude-science`, or `%USERPROFILE%\.claude-science` on Windows).
>
> Files in the folders you granted Claude access to aren't affected unless they're inside the folder that **Data location** shows.

> [tab] macOS
>
> **1. Quit Claude Science**
>
> In the Dock, Control-click the **Claude Science** icon and choose **Quit**. If you started Claude Science from Terminal with `claude-science serve`, also run `claude-science stop`.
>
> **2. Move the application to the Trash**
>
> In Finder, open the **Applications** folder and move **Claude Science** to the Trash. If **Claude Science** isn't there, look in the **Applications** folder inside your home folder.
>
> **3. Remove the Terminal command**
>
> The app also adds a `claude-science` command for Terminal. Remove it with `rm ~/.local/bin/claude-science`.
>
> To remove your data as well, first add your work to Claude at [claude.ai/move-claude-science](https://claude.ai/move-claude-science), then delete the `~/.claude-science` folder. If Claude Science opened in its own window, also delete `~/Library/Application Support/Claude Science`, which holds that window's own settings and stored data.

> [tab] Windows
>
> **1. Quit Claude Science**
>
> Right-click the Claude Science icon in the notification area of the taskbar and choose **Quit Claude Science**. The uninstaller doesn't run while the app is running.
>
> **2. Uninstall the app**
>
> In Windows **Settings**, go to **Apps > Installed apps** and uninstall **Claude Science**, or run `claude-science uninstall` in a terminal. Both keep your data.
>
> > [!WARNING]
> >
> > `claude-science uninstall --purge` removes the app and permanently deletes your projects, artifacts, and conversation history, along with everything else in the same folder, including your own files. The files don't go to the Recycle Bin. To keep your work, leave out `--purge`.
>
> Before you use `--purge`, check your version with `claude-science --version` in a terminal:
>
> * **Version 0.1.73 and later** list what they delete and ask you to type `yes` first. They delete `%USERPROFILE%\.claude-science`, with your sign-in, your environments, and any projects from before you set another data location, and keep a data location outside that folder.
> * **Version 0.1.72 and earlier** don't ask. They delete the folder that **Data location** shows. If that's another folder, `%USERPROFILE%\.claude-science` stays.

> [tab] Linux
>
> For the Linux version under Windows Subsystem for Linux (WSL), run these commands in the Ubuntu terminal.
>
> **1. Stop Claude Science**
>
> ```bash theme={null}
> claude-science stop
> ```
>
> **2. Delete the command**
>
> ```bash theme={null}
> rm ~/.local/bin/claude-science
> ```
>
> If you installed it somewhere else, `command -v claude-science` shows where.
>
> To remove your data as well, first add your work to Claude at [claude.ai/move-claude-science](https://claude.ai/move-claude-science), then delete the `~/.claude-science` folder.

## Troubleshooting first launch

* macOS says the application isn't supported, or the app icon appears crossed out: the app is for the other kind of Mac and can't run on this one. It's no longer offered for download (see [Reinstalling and new computers](/docs/claude-science/update-claude-science#reinstalling-and-new-computers)).
* Nothing opened on macOS, or no browser tab appeared on Linux: on macOS, click **Claude Science** in the Dock, or open it from the **Applications** folder. On Linux, copy the printed URL into a browser on the same machine, or run `claude-science url` to print a fresh one.
* On macOS, some of Claude's tools can't start and the error mentions the Xcode license, usually right after an Xcode update: macOS won't run the Python that comes with Apple's developer tools until the license is accepted. Open Xcode and agree to the license with an administrator account, or run `sudo xcodebuild -license accept` in Terminal, then ask Claude to try again.
* A Claude Science message on Windows says the app was not installed because the file could not be confirmed: the copy you opened still runs but isn't installed. The app is no longer offered for download (see [Reinstalling and new computers](/docs/claude-science/update-claude-science#reinstalling-and-new-computers)). If your IT team distributes the app, ask them why the PC couldn't confirm the file.
* The Windows app reports that it couldn't set up the app window engine: the first launch downloads that engine from `downloads.claude.ai`, and this usually means the app couldn't reach it. Check the internet connection, and on a corporate network ask IT to allow that domain (see [Network requirements](/docs/claude-science/network-requirements)).
* On Linux, the shell reports `command not found` for `claude-science`: `~/.local/bin` isn't on your PATH. Add `~/.local/bin` to your PATH in your shell profile, then open a new terminal.
* On Linux, `claude-science serve` stops with a `Sandbox unavailable:` message that says `bwrap not found in` a list of folders, or `bwrap was found on PATH at` a path: bubblewrap isn't installed in a system folder. In version 0.1.71 and later, Claude Science runs bubblewrap and socat only from the system folders that the message lists or from a copy you've approved. It doesn't search your PATH. Install both with the command for your distribution in the Linux tab of [Open the app](#open-the-app). Without administrator access, [approve a copy of your own](/docs/claude-science/run-on-remote-linux-server#approve-your-own-copy-of-bubblewrap-or-socat) with the `claude-science sandbox approve` command that the message prints. If this happened after you typed `claude-science update`, you can [go back to version 0.1.70](/docs/claude-science/troubleshooting#not-approved). If Anthropic [requires a later version](/docs/claude-science/manage-on-devices#required-updates), Claude doesn't reply on 0.1.70 until you update.
* On Linux, `claude-science serve` stops with a `Sandbox unavailable:` message such as `/usr/bin/bwrap is too old`: the bubblewrap it names is older than 0.8.0. Check its version in a terminal with that path, for example `/usr/bin/bwrap --version`, then upgrade bubblewrap. Ubuntu 24.04's repositories carry a new enough version and Ubuntu 22.04's don't. If you can't upgrade it, [approve a newer copy of your own](/docs/claude-science/run-on-remote-linux-server#approve-your-own-copy-of-bubblewrap-or-socat).
* On Linux, `claude-science serve` stops with `Sandbox unavailable: bwrap cannot create unprivileged user namespaces`: the kernel or an AppArmor profile blocks the sandbox from creating user namespaces. The rest of the message names the settings to check on Ubuntu, Debian, and other distributions, and changing them takes administrator (`sudo`) access.
* On Linux, `claude-science serve` stops with `Sandbox unavailable: socat is required for Linux sandbox networking`: socat isn't installed in a system folder, and Claude Science doesn't search your PATH for it. Install socat with the command for your distribution in the Linux tab of [Open the app](#open-the-app). Without administrator access, you can [approve a copy of your own](/docs/claude-science/run-on-remote-linux-server#approve-your-own-copy-of-bubblewrap-or-socat) so that Claude Science starts. Until socat is in a system folder, environment setup fails with `Package downloads are being blocked by network policy`, because code that Claude runs has no network access. If this happened after you typed `claude-science update`, you can [go back to version 0.1.70](/docs/claude-science/troubleshooting#not-approved). If Anthropic [requires a later version](/docs/claude-science/manage-on-devices#required-updates), Claude doesn't reply on 0.1.70 until you update.
* On Linux, a line starting `[sandbox]` says `sandboxed commands run without network access`, in the terminal where `claude-science serve` runs or in the output of `claude-science logs`: Claude Science started, but the sandbox has no network access. The sandbox runs socat only from system folders such as `/usr/bin`, and doesn't use a copy from conda, pixi, a cluster module, or your home folder, including a copy that you approved. Code that Claude runs can't reach the internet, and environment setup fails with `Package downloads are being blocked by network policy` even when your network blocks nothing. Install socat with the command for your distribution in the Linux tab of [Open the app](#open-the-app), or if you don't have administrator access, ask your system administrator to install it for the whole system.
* Projects from another computer don't appear: by design, Claude Science keeps your work on the computer where it's installed, so each computer starts with its own projects. Your earlier projects are still on the other computer. See [Use Claude Science on more than one computer](/docs/claude-science/multiple-computers).
* Projects you created under another sign-in on this computer don't appear automatically, for example, after you move from a personal plan to your organization's Team plan: your earlier projects are still in that sign-in's folder. Select the **Review** button on the banner at the top of the home screen, or select **Review** next to **Access previously saved Claude Science work on this computer** under **Settings** > **General** > **Account**, to access them. On Team and Enterprise plans, if there's no banner and the setting is grayed out, your admin controls it. See [Access work from another sign-in on your computer](/docs/claude-science/multiple-computers#access-work-from-another-sign-in-on-your-computer).
* Sign-in stops at claude.ai: access to the app has ended for your plan (see [Get your work after app access ends](/docs/claude-science/migration-faq#get-your-work-after-app-access-ends)), your account can't use the Claude Science desktop app (see [Requirements](/docs/claude-science/overview#requirements)), the redirect couldn't return (in a browser tab or in the Windows app, use **Paste code instead**), or your Team or Enterprise organization hasn't [enabled Claude Science](/docs/claude-science/enable-claude-science) yet.
* After you paste a code, Claude Science says the code wasn't recognized or was issued for an earlier sign-in attempt: select **Open on web** again, approve access, and paste the whole new code. If it says `PKCE state missing or expired` instead, select **Back** and follow the steps in [Sign in and complete setup](#sign-in-and-complete-setup) again.