# How the Claude Science desktop app works with your data
Source: https://claude.com/docs/claude-science/how-claude-science-works-with-your-data

What the Claude Science desktop app keeps on your computers, what it sends to Anthropic and how long Anthropic keeps it, who can access it, Anthropic's no-training and ownership commitments, and the controls available to your organization.

> [!WARNING]
>
> **The Claude Science desktop app has closed. Claude Science is now in Claude.**
>
> Access to the standalone Claude Science app ended on December 16, 2026 (January 8, 2027 for Enterprise). **Your saved work won't be deleted, but it won't move automatically.** Add it to Claude at [claude.ai/move-claude-science](https://claude.ai/move-claude-science).

The Claude Science desktop app is client-side software that your organization installs and runs on computers it controls, and Anthropic provides the Claude models the app calls. This page covers what that means for your research data.

## Model training and ownership of your work

On Team and Enterprise plans the [Commercial Terms of Service](https://www.anthropic.com/legal/commercial-terms) apply. Under them Anthropic "may not train models on Customer Content from Services," and, as between the parties and to the extent permitted by applicable law, your organization "retains all rights to its Inputs" and "owns its Outputs," including the analyses, code, and results your researchers produce with Claude Science. Anthropic may use content to improve its models only when your organization otherwise expressly chooses to allow it (see [Is my data used for model training?](https://privacy.claude.com/en/articles/7996868-is-my-data-used-for-model-training)). Safety feedback a member sends when Claude's safeguards pause a chat, including a copy of that conversation, is sent to Anthropic for future improvements to its safety systems. To turn off the ability for your researchers to provide feedback, an Owner can turn off the **Rate chats** toggle under **Organization settings** > **Data and privacy**.

On Pro and Max plans the [Consumer Terms of Service](https://www.anthropic.com/legal/consumer-terms), [Anthropic Privacy Policy](https://www.anthropic.com/legal/privacy), and your Claude privacy settings in the Settings panel apply (see [Legal and compliance](/docs/claude-science/legal-and-compliance)).

### Rated chats

This section applies if you've used Claude Science with your personal account and that account is on a Free, Pro, Max, or Ultra plan, or in a Team or Enterprise organization whose admin has turned on **Rate chats**. When you submit feedback by rating a reply in a chat on claude.ai or in Claude Desktop, the entire current conversation is sent to Anthropic for future improvements to its products and safety models. To learn how long Anthropic keeps it, see [How long do you store my data?](https://privacy.claude.com/en/articles/10023548-how-long-do-you-store-my-data) For Team and Enterprise plans, see [How long do you store my organization's data?](https://privacy.claude.com/en/articles/7996866-how-long-do-you-store-my-organization-s-data)

### Claude Code feedback

This section applies if you've used Claude Science with your personal account and that account is on a Pro, Max, or Ultra plan. When you submit feedback with `/feedback` or `/bug` at the Claude Code prompt, your report and the entire current conversation are sent to Anthropic for future improvements to its products and safety models. To learn how long Anthropic keeps your feedback, see [How long do you store my data?](https://privacy.claude.com/en/articles/10023548-how-long-do-you-store-my-data)

## Where Claude Science desktop app data lives

| Where | What |
| - | - |
| The computer running the Claude Science desktop app | Conversation history, project files and artifacts, saved memory, most settings, and stored credentials, in a local folder Anthropic doesn't host or sync (see [Manage Claude Science on devices](/docs/claude-science/manage-on-devices)) |
| Anthropic | The items listed under [What Anthropic receives](#what-anthropic-receives) |
| Services your organization or members connect | Jobs, files, and queries sent to your SSH hosts, your Modal account, scientific model endpoints, cloud storage, and the external services that local (Featured and custom) connectors, sandboxed code, and remote jobs call, directly from the computer or your own compute and without passing through Anthropic (see [Admin controls](/docs/claude-science/admin-controls#organization-settings)) |

Sign-in tokens and the credentials members store for compute and cloud storage are encrypted on the computer, and the rest of the local folder relies on operating-system permissions, so apply your full-disk encryption and device management policies to it.

## What Anthropic receives

The app sends the following to Anthropic, over TLS and signed in with the member's Claude account (see [Network requirements](/docs/claude-science/network-requirements#app-connections) for the domains):

* **Requests to Claude** every time Claude responds, carrying the conversation so far, including the member's prompts, the contents of files Claude has read (PDFs included), code and command output, connector results, images Claude is shown, and recalled memory facts. Anthropic keeps these as model-call logs (see [What Anthropic keeps and for how long](#what-anthropic-keeps-and-for-how-long)).
* **Web search queries**, run by Anthropic's web search service through a third-party search provider listed among [Anthropic's subprocessors](https://www.anthropic.com/subprocessors).
* **Dictation audio**, streamed to Anthropic's speech-to-text service only while a member dictates. From version 0.1.75, if the app can't use that service, dictation doesn't start. Before that version, in a browser such as Chrome or Edge, the app fell back to the browser's built-in speech recognition when it couldn't use that service. That browser's vendor then processed the audio.
* **Safety feedback**, only when a member sends it from the [**Chat paused** card](/docs/claude-science/safeguards#when-safeguards-flag-a-message) that appears when Claude's safeguards pause a chat, consisting of the member's optional comment and a copy of that conversation (members are reminded before submission) with known credential formats and email addresses redacted. It goes to Anthropic for future improvements to its safety systems. Not accepted from organizations with HIPAA compliance or customer-managed encryption keys.
* **Custom skills a member publishes**, stored with the member's claude.ai skills.
* **Usage telemetry and error reports**, which carry app, device, and timing data, plus account and organization identifiers on telemetry events, but no conversation content, file contents, or file names (see [Telemetry](/docs/claude-science/manage-on-devices#telemetry) for the device setting that turns them, and feedback, off).
* **Calls to connectors Anthropic hosts** from your claude.ai connector directory, which pass through Anthropic's connector service as in claude.ai, plus routine account, settings, and update traffic.

## What Anthropic keeps and for how long

For Team and Enterprise organizations, Anthropic processes this data under the [Data Processing Addendum](https://www.anthropic.com/legal/data-processing-addendum), encrypted at rest and in transit. Model-call logs follow Anthropic's [commercial data retention policy](https://privacy.claude.com/en/articles/7996866-how-long-do-you-store-my-organization-s-data), including its longer retention for content flagged by automated trust and safety systems or required by law.

Requests to models designated [Covered Models](https://support.claude.com/en/articles/15425695-covered-models) are retained for 30 days to support Anthropic's safety work, as [Data retention practices for Covered Models](https://support.claude.com/en/articles/15425996-data-retention-practices-for-covered-models) describes. Feedback submissions are kept under the feedback terms in the same policy.

## Who at Anthropic can access retained content

Human review of model-call logs, published skills, or Compliance API transcripts requires a specific reason, such as reviewing content that automated safety systems flagged, responding to a security incident, or meeting a legal obligation, through a controlled path where access is restricted to personnel whose role requires it and logged as the [Data Processing Addendum](https://www.anthropic.com/legal/data-processing-addendum) describes, and content reviewed this way isn't used to train Claude models. Feedback a member chooses to send is handled separately, as [Model training and ownership of your work](#model-training-and-ownership-of-your-work) describes. [Access Transparency](https://platform.claude.com/docs/en/manage-claude/access-transparency) records don't cover the Claude apps, including Claude Science.

## Controls available to your organization

* **Organization settings** for connectors, skills, the sandbox network allowlist, SSH hosts, Modal, model endpoints, memory, and access to previously saved Claude Science work (see [Admin controls](/docs/claude-science/admin-controls)). There is no organization setting for web search, dictation, or telemetry.
* **US-only inference** (usage-based Enterprise plans) runs model inference for Claude Science requests in the United States, as for your other Claude apps (see [Enable US-only inference](https://support.claude.com/en/articles/15422948-enable-us-only-inference-for-your-organization)).
* **Device configuration** turns off telemetry, error reports, and feedback and relocates the local data folder (see [Manage Claude Science on devices](/docs/claude-science/manage-on-devices)).
* **Running Claude Science next to your data**, on a Linux server or virtual machine you control, keeps datasets on your infrastructure, apart from what Claude reads into the conversation, while Claude's inference runs on Anthropic's service (see [Run on a remote Linux server](/docs/claude-science/run-on-remote-linux-server)).
* **Usage analytics** show adoption and session metrics without conversation content (see [Monitor usage](/docs/claude-science/monitor-usage)).

## Compliance API coverage

On Enterprise plans with the [Compliance API](https://platform.claude.com/docs/en/manage-claude/compliance-api) enabled, your organization gets a record of Claude Science settings changes and its own read-only transcripts of members' Claude Science sessions (coverage is in beta), which are kept for your organization's own retention period (6 years by default) and, in organizations that use customer-managed encryption keys, encrypted under your key. [Retrieve session transcripts](https://platform.claude.com/docs/en/manage-claude/compliance-sessions) describes what a transcript contains and which sessions aren't captured, including those in organizations with HIPAA compliance enabled.

## Customer-managed encryption keys

Organizations that use [customer-managed encryption keys (CMEK)](https://platform.claude.com/docs/en/manage-claude/cmek) can turn on Claude Science. The content Anthropic stores from the app is encrypted under your key, including the model-call logs of members' conversations with Claude, skills members publish, and, for Enterprise organizations with the Compliance API enabled, session transcripts.

The app's conversation history, files, artifacts, and memory are stored on the member's computer and aren't hosted by Anthropic; of these, only what the app sends to Claude reaches Anthropic, where your key covers it as this section describes. Work members send to their own SSH hosts, Modal account, or scientific model endpoints goes directly there, not through Anthropic, and isn't under your key or any Anthropic-managed key, so review those providers' data handling. You can turn these connections off under **Organization settings** > **Claude Science**.

In organizations with CMEK enabled, the app hides the **Send feedback** link on the [**Chat paused**](/docs/claude-science/safeguards#when-safeguards-flag-a-message) card.

## What isn't available for the Claude Science desktop app

Zero data retention (a Claude Code zero-data-retention arrangement covers Claude Code sessions, not Claude Science), Enterprise Frontier Safeguards, coverage under Anthropic's Business Associate Agreement (keep protected health information out of Claude Science), and inference through a third-party cloud platform or your own cloud tenancy aren't available for the Claude Science desktop app. See [Admin controls](/docs/claude-science/admin-controls#how-other-admin-settings-apply-to-claude-science) for how the other claude.ai admin settings apply to the app.

## Related resources

[Commercial Terms of Service](https://www.anthropic.com/legal/commercial-terms), [Data Processing Addendum](https://www.anthropic.com/legal/data-processing-addendum), [subprocessor list](https://www.anthropic.com/subprocessors), [Usage Policy](https://www.anthropic.com/legal/aup), the [Anthropic Trust Center](https://trust.anthropic.com) for certifications and security documentation, and [Admin controls](/docs/claude-science/admin-controls).