# Legal and compliance for the Claude Science desktop app
Source: https://claude.com/docs/claude-science/legal-and-compliance

Legal agreements, compliance certifications, and security information for the Claude Science desktop app.

> [!WARNING]
>
> **The Claude Science desktop app has closed. Claude Science is now in Claude.** This page is about the old app and is kept for reference. See the [current Claude Science docs](/docs/claude-science-in-claude/overview).
>
> Access to the standalone app ended on December 16, 2026 (January 8, 2027 for Enterprise). **Your saved work isn't deleted when access ends.** Add it to Claude at [claude.ai/move-claude-science](https://claude.ai/move-claude-science), or see the [migration FAQ](/docs/claude-science/migration-faq#get-your-work-after-app-access-ends).

Legal agreements, compliance certifications, and security information for the Claude Science desktop app.

## Legal agreements

### License

Your use of Claude Science is subject to:\
[Commercial Terms](https://www.anthropic.com/legal/commercial-terms) - for Team and Enterprise users\
[Consumer Terms of Service](https://www.anthropic.com/legal/consumer-terms) - for Pro and Max users

## Usage policy

### Acceptable use

Claude Science usage is subject to the [Anthropic Usage Policy](https://www.anthropic.com/legal/aup). Advertised usage limits for Pro and Max plans assume ordinary, individual usage of Claude Science.

### Authentication and credential use

Claude Science authenticates with Anthropic's servers using OAuth tokens. OAuth authentication is intended exclusively for purchasers of Claude Pro, Max, Team, and Enterprise subscription plans and is designed to support ordinary use of Claude Science and other native Anthropic applications. More information about how users can authenticate with OAuth tokens can be found in [Logging in to your Claude account](https://support.claude.com/en/articles/13189465-logging-in-to-your-claude-account).\
Anthropic reserves the right to take measures to enforce these restrictions and may do so without prior notice.\
For questions about permitted authentication methods for your use case, please [contact sales](https://www.anthropic.com/contact-sales?utm_source=claude_science\&utm_medium=docs\&utm_content=legal_compliance_contact_sales).

## Security and trust

### Trust and safety

You can find more information in the [Anthropic Trust Center](https://trust.anthropic.com) and [Transparency Hub](https://www.anthropic.com/transparency).

### Security vulnerability reporting

Anthropic manages its security program through HackerOne. [Use this form to report vulnerabilities](https://hackerone.com/4f1f16ba-10d3-4d09-9ecc-c721aad90f24/embedded_submissions/new).\
© Anthropic PBC. All rights reserved. Use is subject to applicable Anthropic Terms of Service.