# Manage the Claude Science desktop app on devices
Source: https://claude.com/docs/claude-science/manage-on-devices

The Claude Science desktop app stores member content locally. See where it writes data and how to deploy its configuration with device management.

> [!WARNING]
>
> **The Claude Science desktop app has closed. Claude Science is now in Claude.** This page is about the old app and is kept for reference. See the [current Claude Science docs](/docs/claude-science-in-claude/overview).
>
> Access to the standalone app ended on December 16, 2026 (January 8, 2027 for Enterprise). **Your saved work isn't deleted when access ends.** Add it to Claude at [claude.ai/move-claude-science](https://claude.ai/move-claude-science), or see the [migration FAQ](/docs/claude-science/migration-faq#get-your-work-after-app-access-ends).

The Claude Science desktop app stores member content locally. This page covers what IT and endpoint teams need to know: where the app writes data, how to deploy configuration with device management, what changes when Claude Science opens in its own window on a Mac, what telemetry is sent, and what members see when Anthropic requires an update.

## Where the app stores data

The app writes to these locations on each member's computer:

Configuration: config.toml in the app's default data folder (`~/.claude-science/config.toml` on macOS and Linux, `%USERPROFILE%\.claude-science\config.toml` on Windows) holds the settings that you can deploy through device management. Every key is optional; the app starts with no file present.\
Data: the app's data directory holds conversations, generated artifacts, delegation configurations, and workspace files in a per-organization subfolder (orgs/`<organization-id>`/), stored as a local database plus files.

Sign-in tokens and the shared package environment live under the default data folder (`~/.claude-science/`, or `%USERPROFILE%\.claude-science\` on Windows) regardless of the data directory. The data directory is the same folder unless another is set. What a wipe does depends on the folder it targets:

* **A wipe of the default data folder** signs the member out, and deletes their environments and any work stored there, including work from before another data directory was set. On Windows and Linux, it also makes custom connectors' sign-ins and the keys and tokens saved under **Settings > Credentials** unreadable, wherever the data directory is.
* **A wipe of the data directory** deletes the member's work, their custom connectors and those connectors' sign-ins, and the keys and tokens saved under **Settings > Credentials**. If that's another data directory, the member stays signed in.

A wipe also removes the work a member could add to Claude, so have members add it first at [claude.ai/move-claude-science](https://claude.ai/move-claude-science) and copy any other files they need from the data folder. After a wipe, the member signs in again if signed out, and sets up again any connectors or keys that the wipe deleted or left unreadable.

On Windows and macOS, the program is in these places:

* **Windows**: the program itself installs per user to `%LOCALAPPDATA%\Programs\ClaudeScience` and registers under the signed-in user's **Settings > Apps > Installed apps** rather than machine-wide. The app also writes launch logs and state to `%LOCALAPPDATA%\ClaudeScience` and keeps a sandbox state folder under `%LOCALAPPDATA%`, and it unpacks components it runs, such as the app window engine and the sandbox launcher, under the data folder, so allow-listing by path needs both the program folder and the data folder. Uninstalling from Windows **Settings**, with `claude-science uninstall`, or with the uninstall entry's `QuietUninstallString` removes the program and sandbox state and keeps the data directory and `%LOCALAPPDATA%\ClaudeScience`.
* **macOS**: the app is **Claude Science** in the **Applications** folder, or in the **Applications** folder inside the member's home folder. When Claude Science opens in a browser tab, it runs its program from a copy at `~/.claude-science/bin/claude-science`. When it opens in its own window, it runs the program from inside the app. In its own window, Claude Science also keeps window settings, logs, and the window's page storage, which includes unsent message drafts, in `~/Library/Application Support/Claude Science` (see [Macs where Claude Science opens in its own window](#macs-where-claude-science-opens-in-its-own-window)).

Your endpoint tooling governs these folders the same way it governs any other local application data. Anthropic doesn't host a copy of these folders, so Custom Data Retention and Org Data Export don't reach them. [How Claude Science works with your data](/docs/claude-science/how-claude-science-works-with-your-data) covers what Anthropic does receive from the app, including the session transcripts available to Enterprise organizations with the Compliance API enabled.

> [!WARNING]
>
> On Windows, `claude-science uninstall --purge` removes the program and permanently deletes the member's data and `%LOCALAPPDATA%\ClaudeScience`. Version 0.1.73 and later delete the default data folder, with everything in it, and keep a data directory outside it. Version 0.1.72 and earlier delete the data directory wherever it is, without asking to confirm, and keep the default data folder if the data directory is outside it. Leave `--purge` out of removal scripts unless you want to delete the member's work.
>
> In version 0.1.73 and later, `claude-science uninstall --purge` asks for a typed `yes` unless you add `--yes` or `--quiet`. With neither flag and no terminal, version 0.1.73 and later exit with code 4 and remove nothing, not even the program. In version 0.1.73 and later, `--quiet` without `--yes` keeps the default data folder if the data directory is outside it. Earlier versions reject `--yes` and then remove nothing.

## Deploy configuration with device management

To set configuration keys organization-wide, deploy the per-member config.toml (at the path given under [Where the app stores data](#where-the-app-stores-data)) through your MDM or endpoint tool. Claude Science doesn't read its settings from a system-level managed-preferences file or registry policy keys, so there's no native MDM configuration channel on any operating system. Deploying the per-member config.toml is the supported approach. The sandbox network allowlist and the package mirror can instead be set once for every member under **Organization settings** > **Claude Science** (see [Organization settings](/docs/claude-science/admin-controls#organization-settings)). The keys most relevant to admins are:

| Key | Effect |
| - | - |
| `disable_telemetry = true` | Stops the app from sending product-usage telemetry and error reports to Anthropic. |
| `data_dir = "<path>"` | Keeps conversations, artifacts, and workspaces in a managed location (for example, a new folder your backup tooling covers). Work already on the computer stays in the old folder, and Claude Science no longer shows it. On macOS, keep the data folder inside the member's home folder. |
| `auto_update = false` under `[update]` | Turns off the background check for updates. On a Mac where Claude Science opens in its own window, the key requires version 0.1.69 or later. A member can still check for and install an update from inside Claude Science. |
| `enabled = false` under `[sandbox.network]` | Blocks network access from the app's local code-execution sandbox. The similarly named `network_isolated` key under `[sandbox]` doesn't control this. |

Put `disable_telemetry` and `data_dir` at the top of the file, above the first line in square brackets, such as `[update]`. Below such a line, Claude Science ignores them and shows no message. Moving a `data_dir` line up from below such a line doesn't move work already on the computer, so members can stop seeing it in Claude Science.

The [configuration file reference](/docs/claude-science/configuration-file-reference) documents the network-related keys and their defaults, and [Use Claude Science on a corporate network](/docs/claude-science/corporate-networks) covers the proxy, TLS-inspection, and mirror settings.

## Macs where Claude Science opens in its own window

On a Mac, Claude Science opens either in a browser tab or in its own window. When a member installs an update from inside Claude Science, the update can switch Claude Science to its own window. It switches only if the member's account owns the installed app and can replace it, so a copy that device management installed as root never switches. When the account that owns the app switches it, Claude Science opens in its own window for every account that opens that copy.

Claude Science in its own window has the bundle identifier `com.anthropic.claudescience`, so macOS treats it as a different app from Claude Science in a browser tab. Add an entry for `com.anthropic.claudescience` to any Privacy Preferences Policy Control (PPPC) profile that grants Claude Science access. An allow-list rule on the Apple Team ID `Q6L2SF6YDW` covers both apps, and also the app's helper programs, which are signed with identifiers such as `com.anthropic.claudescience.helper`.

Claude Science in a browser tab and in its own window get updates in different ways:

| What differs | In a browser tab | In its own window |
| - | - | - |
| Updates | Checks in the background and shows **Update available** | Downloads updates by itself and installs them when the app quits |
| Connections for updates | Use the app's proxy settings | Use the proxy in macOS network settings and the certificates that macOS trusts (see [Proxy and certificates for updates in the Mac app window](/docs/claude-science/corporate-networks#proxy-and-certificates-for-updates-in-the-mac-app-window)) |

If the member's account can't write to the app or its folder, Claude Science in its own window doesn't check for updates in the background. The member can still choose **Claude Science > Check for App Updates…**, and macOS then asks for an administrator's password to install the update.

Setting `auto_update = false` under `[update]` doesn't stop Claude Science from switching to its own window, because a member can still install an update from inside Claude Science.

## Telemetry

The app sends product-usage telemetry (event counts and timings, not conversation content) to Anthropic. There's no in-app setting for this; consent is covered by your organization's acceptance of Anthropic's commercial terms.

When the app runs into an error, it also sends an error report to the error-reporting service Anthropic uses that identifies the error type and where it occurred in Claude Science's own code. The report includes the app version, its runtime version, the operating system version, and the app's most recent telemetry events. The app redacts each report on the member's computer before sending it: error messages are removed, and code locations outside Claude Science's own code are blanked. Reports contain no conversation content, research data, file contents, or file paths, and no usernames, account identifiers, or organization identifiers.

To turn telemetry and error reports off on managed devices, use either of:

Set disable_telemetry = true at the top of config.toml, above the first line in square brackets (deployable through MDM).\
Set the DO_NOT_TRACK environment variable (for example to 1) where the app reads it at launch. See [How the environment variables reach the app](/docs/claude-science/corporate-networks#how-the-environment-variables-reach-the-app).

Both are device-level settings. There's no per-member or per-organization telemetry toggle in Organization settings.

## Endpoint detection and response

Claude Science runs analysis code inside a local sandbox on the member's computer. On macOS, sandboxed analysis processes run as ordinary child processes and are visible to host-level EDR tools. On Windows, they run under the member's account inside a Windows AppContainer, the operating system's built-in app isolation, started by a sandbox launcher that ships inside the app, without WSL or Hyper-V. Windows asks once, optionally, for administrator approval so that Command Prompt scripts and git can run inside cells and PowerShell cells can change folders, while Python and R cells work without it. If security software holds the sandbox launcher or quarantines files in an analysis environment, Claude Science names the affected folder in its error message so you can add an exclusion. On Linux, sandboxed processes run inside a separate PID namespace with an isolated process view, so host-level EDR won't see them as ordinary children of the app.

## Windows signing certificate

Claude Science for Windows is signed by Anthropic, PBC. If your security software allows apps by their signature, allow the publisher, Anthropic, PBC, rather than one exact certificate, because a renewed certificate has a new thumbprint.

If you allow by SHA-1 thumbprint, keep both of these on your list until every PC runs version 0.1.61 or later:

* **From version 0.1.61**: `60C2D9C51F09822FFF4F194DE9EEDB67451292D1` (valid until October 28, 2027)
* **Through version 0.1.60**: `0D7581D2C51C59DF686C3000C70BF543F9F6C6CB`

Windows still treats versions signed with the certificate used through version 0.1.60 as validly signed after that certificate expires, because each signature carries a trusted timestamp.

## Required updates

Anthropic may set a minimum supported version of the app. When a member's installed version falls below that floor, the app tells the member to [update Claude Science](/docs/claude-science/update-claude-science), and Claude doesn't reply until the member updates. Admins don't configure this floor; it's set by Anthropic. If you've turned off the background check for updates, tell members to update from inside Claude Science when Anthropic raises the floor. The app is no longer offered for download, so your MDM or endpoint tool can push only copies you already have.