# Claude Science migration FAQ
Source: https://claude.com/docs/claude-science/migration-faq

Claude Science has moved from the standalone app [into Claude](https://claude.ai/science), and you can bring your work with you.

> [!WARNING]
>
> **The Claude Science desktop app has closed. Claude Science is now in Claude.**
>
> Access to the standalone Claude Science app ended on December 16, 2026 (January 8, 2027 for Enterprise). **Your saved work won't be deleted, but it won't move automatically.** Add it to Claude at [claude.ai/move-claude-science](https://claude.ai/move-claude-science).

Claude Science isn't going away. Once you turn on Claude Science (beta) in Claude, you can still analyze data, connect to remote compute, search scientific databases, review the literature, and create reproducible figures. Your work stays on your computer or server, and you can bring it into Claude even after access to the standalone app ends. On Team and Enterprise, your admin may need to allow it first. If it isn't available to you yet, see [What if I can't use Claude Science in Claude, or add my work, yet?](#what-if-i-cant-use-claude-science-in-claude-or-add-my-work-yet)

The app's end dates apply even if Claude Science isn't available to you yet. You don't need the standalone app to [add your work to Claude](#how-do-i-move-my-app-work-to-claude). The app is no longer available to download, including to reinstall it or use it on another computer.

## Get your work after app access ends

If you can't sign in to the standalone Claude Science desktop app, **your projects, chats, and saved files are still on the computer or server where you used it.** You don't need the app to add them to Claude.

On Team and Enterprise, your admin may need to allow adding your work first. Organizations with HIPAA compliance enabled can't add work after March 31, 2027.

1. On that computer, quit the standalone Claude Science app if it's open. Closing its window isn't enough.
2. Go to [claude.ai/move-claude-science](https://claude.ai/move-claude-science).
3. Follow the steps to choose the projects to add.

> [!WARNING]
>
> Don't erase that computer or delete the `.claude-science` folder (or any other data location you chose). It may have the only copy of your app work.

* **You used a server or uninstalled the app:** You can [still add your work](#what-if-i-used-another-computer-or-a-server-or-uninstalled-the-app).
* **You need a file now, or can't add your work:** [Copy your files without the app](#how-do-i-get-my-files-without-the-app).

## Member FAQs

> [accordion] I used to use the app. Is Claude Science going away?
>
> No. It's the same Claude Science, now in Claude. Your projects can come with you, with their chats and files. Project memory can too, unless your organization has HIPAA compliance enabled. Some connections need setting up again, including remote compute, which your admin may need to allow first.

> [accordion] What's new in Claude?
>
> Claude Science works alongside the chats, skills, and connectors you already have in Claude.
>
> * **Work from any computer:** There's nothing to install. Code runs in the cloud by default, and work you do in Claude follows you from one computer to the next.
> * **Check in from your phone:** Start a long job on your server or cluster, then [check on it from the Claude mobile app](/docs/claude-science-in-claude/your-own-compute#check-on-a-job-from-your-phone).
> * **Explore results in redesigned viewers:** On a computer, open figures, proteins, molecules, and genome tracks. [Click part of a figure](/docs/claude-science-in-claude/artifacts#question-or-refine-a-result-with-claude) to ask about it or change it.
> * **Send a link to a result:** Open a figure, table, or protein structure and select **Share**.
> * **Work with your team (Team and Enterprise):** [Share a new analysis or a project you moved](/docs/claude-science-in-claude/work-with-your-team), so teammates can explore your results and pick up where you left off.
> * **Build a pipeline once for your lab (Team and Enterprise):** [Bundle it as a plugin](/docs/claude-science-in-claude/work-with-your-team#share-a-pipeline-as-a-skill-or-plugin) that teammates can run on their own data.
> * **Choose when Claude checks its work:** The Reviewer runs on demand by default, which helps you manage your usage. Turn on [auto-review](/docs/claude-science-in-claude/core-concepts#auto-review) when you want it.
>
> On Team and Enterprise, your admin may need to turn on some of these, and some aren't available to every organization.

> [accordion] Will I lose access to my Claude Science app work?
>
> Your app work won't be deleted. It stays where it is, but you can't open it in the app after your app access ends. You can still add it to Claude later (on Team and Enterprise, if your admin allows it and it's available for your organization) by visiting [claude.ai/move-claude-science](https://claude.ai/move-claude-science). Organizations with HIPAA compliance enabled can't add work after March 31, 2027.
>
> The app [clears](/docs/claude-science/troubleshooting#a-file-that-claude-made-is-gone) files that Claude made but didn't save as artifacts or into your folders, like some results of remote jobs, and they don't come over. You can still [copy results that stayed on your cluster or server](#what-happens-to-running-jobs-when-my-app-access-ends).
>
> Work you did in the standalone app after adding your projects to Claude isn't added automatically. To bring it over, add your work again, unless you've since shared, upgraded, or archived the project in Claude.

> [accordion] How do I move my app work to Claude?
>
> Your app work is saved on the computer or server where the app is installed, not in your Claude account, so we can't move it for you automatically. You choose what to add. Adding work uploads a copy to your Claude account. The originals stay where they are.
>
> 1. On the computer where you used the app, quit the app if it's open. Closing its window isn't enough.
> 2. Open [claude.ai/move-claude-science](https://claude.ai/move-claude-science). Check that you're signed in to the Claude account and organization you want to add your work to.
> 3. Follow the steps to choose the **orgs** folder inside your Claude Science folder.
> 4. Choose the projects to add, and review what comes with them.
>
> If you used another account or organization on the same computer, you can add its work, too. Some organizations' work can't be added to another. You also may not be able to add work from a Team or Enterprise organization that you've left or that you use with a different login. The copy follows the settings of the account or organization you add it to, so make sure you're allowed to move it. Memories about you, websites you allowed, and skills you published don't come with it. To add your memories, and on Pro, Max, or Ultra the websites you allowed, sign in to the account and organization you used them with.
>
> How long it takes depends on how much you add. You can add more at any time, including after your access ends, and you don't need access to the standalone app to do it. Organizations with HIPAA compliance enabled can't add work after March 31, 2027.
>
> On Team and Enterprise, your admin may need to turn on Claude Science or allow you to add your app work first, or adding may not be available for your organization yet.

> [accordion] What if I used another computer or a server, or uninstalled the app?
>
> The standalone Claude Science app keeps your work in a folder called `.claude-science` in your home folder, unless you chose another location, which the app shows in Settings > Storage > Data location. A location you chose in Settings is also on the line that starts with `data_dir =` in `.claude-science/config.toml`. Don't delete the folder.
>
> If you chose another location, `.claude-science` may also have an **orgs** folder, with earlier projects. Add your work from both locations, one at a time.
>
> * **Another computer:** Repeat the steps on each computer where you used the app. You can't add app work from a phone.
> * **Uninstalled:** Uninstalling keeps your work in that folder. You can't reinstall the app, but you don't need it to add your work to Claude. On Windows, don't uninstall with `--purge`, which permanently deletes your work.
> * **Remote server:** Stop the app on the server with `claude-science stop`. If your institution's data policies allow it, copy the **orgs** folder from that folder on the server to your computer, then follow the same steps and choose the copied folder.

> [accordion] What comes over, and what doesn't?
>
> > [!NOTE]
> >
> > If your organization has HIPAA compliance enabled, your skills, Specialists, and memories (including project memory) don't come over. Neither does what your code printed, unless something that comes over repeats it. If you still have access to the standalone app, [download or copy your skills and Specialists](#how-do-i-download-my-work-from-the-app) to keep them.
>
> **Comes over with the projects you choose:**
>
> * Chats. You can continue each one where you left off, unless your organization uses Claude Science [in Cowork only](/docs/claude-science-in-claude/overview#how-claude-science-differs-in-cowork). Very long chats show their first and newest messages, with the full text as a file in the project. A chat that can't be added as a chat comes as a text file in its project.
> * Saved files, including figures and PDFs, with a record of how each was made where the app saved one. To use a file over 30 MB that came over, start a new chat in its project.
> * Project instructions.
> * Project memory. Claude uses it in new chats in the project. In chats you moved, Claude can read it but can't add to it. If memory is off in a moved chat, start a new chat in the project.
>
> A project with more than about 2,000 files or 10 GB may come over as several projects, with "(older chats)" or "(more files)" after the name.
>
> **These come too, if you choose them:**
>
> * Memories about you.
> * Specialists, each as its own plugin you can turn on or off.
> * Custom skills, including drafts, uploads, and GitHub imports. Published skills are already in Claude.
> * Websites you allowed (Pro, Max, and Ultra).
>
> Featured connectors are included in Claude Science. Specialists and skills arrive turned off if they were off in the app, or had restrictions there that can't carry over. You can turn them on in Plugins or Customize, whichever your sidebar shows.
>
> Specialists and custom skills keep their instructions, but steps that used tools only the app had, like its environment manager, may not run in Claude. If a step doesn't run, ask Claude for another way to do it.
>
> **Doesn't come over automatically, but you can set it up again in Claude:**
>
> * Connector sign-ins, custom connectors, and cloud storage connections, where Claude supports them. On Team and Enterprise, an Owner usually [adds custom connectors](/docs/connectors/custom/add-unlisted#on-a-team-or-enterprise-plan), then you connect with your own account.
> * You can set up remote compute, like clusters and lab machines (Pro, Max, and Ultra, or Team and Enterprise where it's available, if your admin allows it). It now connects over HTTPS with remote control, which we recommend, or over SSH.
> * Permissions you gave the app. Add folders from the + menu in the Claude desktop app, choose Auto or Manual in the chat box, and choose "Always allow" for connector actions when Claude asks. The same choice is in Plugins or Customize > Connectors, whichever your sidebar shows. On Team and Enterprise, your admin may limit these options.
> * Websites you allowed (Team and Enterprise). Copy your list, or find it in the full report you can download after adding, and ask your admin to add them.
> * Package mirror settings saved on your computer. You can [use a package mirror](/docs/claude-science-in-claude/tools-and-environments#use-a-package-mirror) in the virtual machine on your own computer.
> * API keys for sites that a plugin lists (on Team and Enterprise, once your admin turns it on). You can [save the key again](/docs/claude-science-in-claude/connectors-and-skills#save-an-api-key-for-a-site) in Claude. Claude doesn't use the key while the site is in your allowed websites.
> * Modal connections. New [plugin](https://claude.ai/directory/modal) for Modal available in the Claude Directory. You keep your Modal account, images, and data.
> * BioNeMo NIM connections. New [plugin](https://claude.ai/directory/plugins/ccda11ff-a89f-4ea5-978a-c4d053db6028@anthropic-plugin-directory) for NVIDIA BioNeMo NIM available in the Claude Directory.
>
> **Doesn't come over, and isn't available in Claude yet:**
>
> * Other saved credentials, like passwords and API keys for sites that no plugin lists. Some services let you sign in instead.
>
> **Doesn't come over, and stays where it is:**
>
> * Older versions of files.
> * Files over 250 MB. The limit is 30 MB for most images, for some other files, and on the Free plan. You can attach some skipped files to a chat separately. If a file within these limits was skipped for its size, add your work again.
> * Files that look like credentials.
> * Files you hid. If you still have access to the standalone app, you can bring them over: open the project's **Files**, select **Artifacts > Hidden**, and choose **Unhide** from each file's menu. Then quit the app and add your work again.
> * Bookmarks, side chats, and unsent comments. If you still have access to the standalone app, copy any text you want to keep.
> * Code you typed in a chat's **Notebook**, and what it printed, except code in the record of how a saved file was made. If you still have access to the standalone app, you can keep a copy: open the chat's menu, choose **View notebook**, then select **.ipynb**. You get a zip file. Its notebooks don't include plots. Repeat for each chat.
> * Other tools' results, helper agents' replies, and earlier versions of edited messages. Most code Claude ran comes as separate files in the project, with what it printed, and doesn't show in chats.
> * Specialists and custom skills, if your admin blocks custom skills (Team and Enterprise). If you still have access to the standalone app, you can download or copy them. See "How do I download my work from the app?"
>
> When you finish, you'll see any skipped skills, Specialists, or large files on the last screen, and you can download the full report. On Pro, Max, and Ultra, that screen also has an **Add** button for some of your custom connectors, so you don't have to type them in again. To keep older versions of files, see "How do I download my work from the app?"

> [accordion] What's changing?
>
> In Claude, you use Claude Science in a chat instead of in a separate app. On Team and Enterprise, some features, like searching scientific databases and connecting to remote compute, may not be available for your organization.
>
> * **Where code runs:** In the cloud by default, where data loaded in memory may be cleared sooner when a chat is idle. This doesn't delete your files, but Claude may need to rerun code to load your data again.
> * **Your own compute:** You can [connect remote compute](/docs/claude-science-in-claude/your-own-compute), like your HPC cluster, for GPU and other large jobs. For smaller jobs, you can run code on your own computer through the Claude desktop app (on Enterprise, once your admin turns it on), which keeps data loaded longer. To help protect your Mac or Windows PC, code there runs by default in a virtual machine, separate from your other software and from files you haven't added.
> * **Websites:** In the cloud, code can reach the sites your plugins and settings allow. To add one, go to Settings > Capabilities (on Team and Enterprise, ask your admin), wait a few minutes, then start a new chat.
> * **Auto-review:** Off until you [turn it on](/docs/claude-science-in-claude/core-concepts#auto-review), even if it was on in the app. It draws down your usage faster. It runs when Claude finishes an analysis, not partway through. On Team and Enterprise, your admin needs to allow it first. If it doesn't run in a chat you added from the app, start a new chat. If auto-review is off, you can still [run the Reviewer on demand](/docs/claude-science-in-claude/overview#check-claude%E2%80%99s-work).
> * **Side chats, including `/btw`:** Not available yet. We're exploring ways to let you break in without stopping Claude's work.
> * **Molecule sketcher:** On a computer, ask Claude for a molecule file, open it, and select **Edit** to draw. Select **Done**, then **Save** to have Claude [save your edit](/docs/claude-science-in-claude/interactive-viewers#edit-a-molecule).
> * **Projects:** Projects you add from the app become classic projects, where you can use Claude Science.

> [accordion] Can Claude Science run code on my own computer?
>
> Yes, [through the Claude desktop app](/docs/claude-science-in-claude/your-own-compute#on-your-own-computer) on a Mac, a Linux computer, or a Windows PC. On Enterprise, your admin needs to turn it on first. To help protect your Mac or Windows PC, code runs by default in a virtual machine, separate from your other software and from files you haven't added. Code there can read and save files in folders you add to the chat. You can run code directly on an Apple silicon Mac, a Linux computer, or a [Windows 11 PC](/docs/claude-science-in-claude/your-own-compute#run-code-directly-on-windows) to use its installed software (on Team and Enterprise, once your admin allows it), but your files are less protected than in the virtual machine. Otherwise, for large files, large jobs, or GPUs, [connect a server or cluster](/docs/claude-science-in-claude/your-own-compute#on-a-server-lab-machine-or-cluster) instead. When you connect your own Apple silicon Mac or Linux computer the same way, Claude works with large files where they are and can use the computer's GPU (on a Mac, [with extra setup](/docs/claude-science-in-claude/your-own-compute#use-the-gpu-on-a-mac)). On Windows, [connect to Windows Subsystem for Linux (WSL)](/docs/claude-science-in-claude/your-own-compute#connect-to-wsl-on-windows).

> [accordion] Can I connect my lab's server or cluster?
>
> Yes, if it runs Linux (including [WSL](/docs/claude-science-in-claude/your-own-compute#connect-to-wsl-on-windows)) or is an Apple silicon Mac. If you used SSH in the standalone app, you still can. Connect each machine again, in either of these ways:
>
> * **Remote control (recommended):** [Run one command on the machine](/docs/claude-science-in-claude/your-own-compute#connect-with-remote-control). Code runs in a [sandbox](/docs/claude-science-in-claude/your-own-compute#turn-off-the-sandbox) by default. This helps keep your machine and data safe by limiting which files and sites the code can reach.
> * **SSH:** [Connect from the Claude desktop app](/docs/claude-science-in-claude/your-own-compute#connect-over-ssh) with your existing SSH key. As in the standalone app, shell commands run without a sandbox.
>
> On Team and Enterprise, SSH is on by default, and your admin needs to turn on remote control. These options aren't available to every organization yet. HIPAA organizations can't use remote control, and have [their own steps for SSH](/docs/claude-science-in-claude/your-own-compute#hipaa-organizations).

> [accordion] What if I can't use Claude Science in Claude, or add my work, yet?
>
> Your app work stays where it is. If you still have access to the standalone app, download anything you'll need in the meantime. If your access has ended, see how to [copy your files](#how-do-i-get-my-files-without-the-app) and [read your chats](#how-do-i-read-my-chats-without-the-app) without the app. Check [claude.ai/science](https://claude.ai/science) to see if Claude Science is available to you.
>
> * **Your plan:** Claude Science needs a Pro, Max, Ultra, Team, or Enterprise plan. It's in beta, and isn't available to some Team and Enterprise organizations yet. If you're on the Free plan and used the app with this account, you may be able to add some of your app projects to Claude at [claude.ai/move-claude-science](https://claude.ai/move-claude-science), but you need a paid plan to use Claude Science.
> * **Your admin hasn't set it up:** If it's available for your organization, ask your admin to turn on Claude Science on the [admin settings page](https://claude.ai/admin-settings/claude-science). If you see **Request access** at [claude.ai/science](https://claude.ai/science), select it to ask them.
> * **Your admin doesn't allow you to add app work to Claude:** Keep your own copies of your files and chats. If your admin allows it later, you can still add your original work.
>   See [What if my organization doesn't allow adding my app work to Claude?](#what-if-my-organization-doesnt-allow-adding-my-app-work-to-claude)
> * **Your organization is waiting for access:** You may be able to [add your app work to Claude](https://claude.ai/move-claude-science) in the meantime, if your admin allows it.

> [accordion] What if my organization doesn't allow adding my app work to Claude?
>
> Your app work won't be deleted. It stays on the computer or server where you used the app, but you can't open it in the app after December 16, 2026 (January 8, 2027 for Enterprise).
>
> 1. **Ask your admin if they can allow it.** A small number of organizations don't have this option yet because of their data and compliance configuration.
> 2. **If you still have access to the standalone app, download what you need.** See [How do I download my work from the app?](#how-do-i-download-my-work-from-the-app) After access ends, you can [copy your files without the app](#how-do-i-get-my-files-without-the-app).
> 3. **Keep your [Claude Science folder](#what-if-i-used-another-computer-or-a-server-or-uninstalled-the-app).** If your organization allows you to add your app work to Claude later, you can still add your work, even after your access to the standalone app ends. Organizations with HIPAA compliance enabled can't add work after March 31, 2027.

> [accordion] How do I download my work from the app?
>
> You don't need to download your work to move it to Claude. Download it only if you can't add it at [claude.ai/move-claude-science](https://claude.ai/move-claude-science) or if you want your own copies, like of older file versions. If your organization has HIPAA compliance enabled, download or copy your skills and Specialists, since they don't come over.
>
> These steps need access to the standalone Claude Science app. If your access has ended, see how to [copy your files](#how-do-i-get-my-files-without-the-app) and [read your chats](#how-do-i-read-my-chats-without-the-app) without it.
>
> * **Files Claude created:** Open a project, select its name, then **Download artifacts…**. Check the files you want (hidden files start unchecked), then select **Download**. You get a zip file with the newest version of each file, without comments. Repeat for each project.
> * **Files you uploaded:** Open **Files** and choose **Download** from the file's menu.
> * **Older versions of a file:** Open the file, use the arrows next to the version number, like v3, to go to the version you want, then select the **Download** icon. Older versions are marked "(old)." Repeat for each version.
> * **Chats:** Open the chat's menu, choose **Export session**, then select **Download**. You get a JSON file of the chat. It doesn't include files, so download those too. Repeat for each chat.
> * **Custom skills:** Open **Settings > Skills**, select a skill, then choose **Download skill** from its menu. Repeat for each skill. Skills marked **Draft** can't be downloaded, but you can copy their folders from the **skills** folder inside your **orgs** folder.
> * **Specialists:** Open **Settings > Specialists**, select one, and copy its **Instructions**. Note its description, skills, and connectors, too. Repeat for each Specialist.

> [accordion] How do I get my files without the app?
>
> Files that the standalone Claude Science app saved to your projects, like figures and reports, are ordinary files on the computer or server where you used the app.
>
> 1. Search the **orgs** folder for one word from the file's name, such as "figure". If you [chose another location](#what-if-i-used-another-computer-or-a-server-or-uninstalled-the-app), search its **orgs** folder too.
>    * **Mac or Linux:** In a terminal, run `find ~/.claude-science/orgs -iname "*figure*"` to list each match's path. On a Mac, paste a path in **Go > Go to Folder** in Finder.
>    * **Windows:** Paste `%USERPROFILE%\.claude-science\orgs` in File Explorer's address bar, then search for `*figure*`.
>    * **If you don't see your file:** Search for its extension instead, like `*.csv` in place of `*figure*`. Names in this folder leave out accented and non-English letters, and a file renamed in the app may still have its old name.
> 2. Copy the files you need. Each version is a separate file, with a name like `v1a2b3c4d_Figure2.png`. Don't move, rename, or edit the originals, so you can still add them to Claude.
>
> These steps don't include chats. To get your chats, or copy your files all at once, see [How do I read my chats without the app?](#how-do-i-read-my-chats-without-the-app)

> [accordion] How do I read my chats without the app?
>
> Add them to Claude at [claude.ai/move-claude-science](https://claude.ai/move-claude-science). If you can't, and you're allowed to use [Claude Code](https://code.claude.com/docs/en/overview) with those chats, it can read them and save them on your computer, along with copies of your files.
>
> 1. Fully quit the standalone Claude Science app (on a server, run `claude-science stop`), and start Claude Code on the same computer or server.
> 2. Paste this prompt into Claude Code. If you started the app with `--data-dir` or `--config`, add your data folder's path to the prompt.
>
> ```text wrap theme={null}
> Export all my Claude Science app chats from the operon-cli.db files in ~/.claude-science/orgs, and in the data_dir of ~/.claude-science/config.toml if it has one, to Markdown in a new folder, and copy my saved files there under the names they have in the app, if my disk has room for them. Work from copies, including any -wal files, and don't change the originals. On Windows, you can read them with the built-in winsqlite3.dll.
> ```
>
> If you can't use Claude Code, see [What if my organization doesn't allow adding my app work to Claude?](#what-if-my-organization-doesnt-allow-adding-my-app-work-to-claude)

> [accordion] What happens to running jobs when my app access ends?
>
> Jobs that Claude [sent to a cluster or server over SSH](/docs/claude-science/remote-compute-clusters#running-jobs) keep running until they finish or reach their time limit, but their results don't move to Claude automatically.
>
> To get the results of a job that was still running when your access ended, or files over about 100 MB that stayed on your cluster or server:
>
> 1. Find the scratch directory that the standalone app used on your cluster or server. If you're not sure where it is, try common locations like `$SCRATCH`, `$WORK`, `/scratch/$USER`, `~/scratch`, or `~/.claude-science-scratch`.
> 2. Once the job finishes, log in to your cluster or server and run `ls -lt <scratch directory>/.claude-science/jobs/`. Each job has its own folder, with the most recently changed first.
> 3. Copy the files you need from the job's folder.
>
> Modal jobs also keep running and billing, but their results can be lost unless Claude [wrote them to a Modal Volume](/docs/claude-science/compute-providers#running-cloud-jobs).

> [accordion] Do Claude Science plugins work in Claude Code?
>
> Not yet. You can use Claude Science in chats in Claude on the web and in the Claude desktop app.

> [accordion] How do I download a file after I add it to Claude?
>
> Open the project on claude.ai or in the Claude desktop app, and select **Files** or **Context**, whichever you see. Open the file, then select the **Download** icon. Some file types, like `.exe` and `.js`, can't be downloaded.

> [accordion] Who can see my work after I add it?
>
> Projects you add are private to you until you share them. On Team and Enterprise, they're stored in your organization's account, and your organization may be able to access them, like through data exports.

## Admin FAQs

> [accordion] What do I need to do?
>
> After the transition, access is simpler. Members use Claude Science in the same place as their other work in Claude, and you no longer manage a separate app. Some settings from the Claude Science app don't carry over, so review your Claude settings before you turn it on. Some features, like searching scientific databases and connecting to remote compute, may not be available for your organization. If your organization has zero data retention for Claude Code, follow [these steps](/docs/claude-science-in-claude/overview#organizations-with-zero-data-retention) in place of steps 1 and 2 below. If it has HIPAA compliance enabled, start with [the steps for HIPAA organizations](/docs/claude-science-in-claude/overview#hipaa-organizations).
>
> Once Claude Science is available for your organization, follow these steps, even though member access to the standalone app has ended:
>
> 1. If Chat and Cowork unified is off, decide who should get it. **Turning it on gives it to everyone with a User, Admin, or Owner role**, even if they don't use Claude Science. To leave members out on Enterprise, first give them a [custom role](https://support.claude.com/en/articles/13930452-manage-custom-roles-on-enterprise-plans) with the features they need, set their role to **Custom**, and check that none of their custom roles includes **Chat and Cowork unified**. When you're ready, go to **Organization settings > Capabilities**, make sure **Cloud code execution and file creation** is on, then turn on **Chat and Cowork unified**. If you see a list of custom roles, uncheck any that shouldn't get it. To keep Chat and Cowork unified off, [set up Claude Science for Cowork](/docs/claude-science-in-claude/overview#organizations-without-chat-and-cowork-unified) (with fewer features) in place of steps 1 and 2.
> 2. Go to **Organization settings > Claude Science**, select **Set up**, and follow the steps to turn on Claude Science in Claude. Having the standalone Claude Science app turned on doesn't do this for you. Network access in **Set up** applies to your whole organization and usually starts on. If you use custom roles, members who should use Claude Science also need **Chat**, **Code execution and file creation**, and **Chat and Cowork unified** in **Organization settings > Roles**. Editing a role changes it for everyone who has it. To give these to just your scientists, create a new role and assign it to a group with only those members. They keep their other permissions. A new role starts with all your organization's models, so if you [limit models or effort by role](/docs/organization/model-access#how-model-access-combines-across-custom-roles), set the same limits on its **Models** tab.
> 3. If you see **Allow members to add previous Claude Science app work**, make sure it's on, so members can add their app work and keep working on it in Claude.
> 4. On Enterprise, check that the right members have access. In set-up, if you limited the app by role, **Only certain groups** starts selected. If you keep it, no connectors are added, and no plugins turn on until you [add groups](https://support.claude.com/en/articles/13837433-manage-plugins-for-your-organization) at the end of set-up. To add groups later, go to [**Organization settings > Claude Science**](https://claude.ai/admin-settings/claude-science) and select **Set access** next to each set of plugins. For adding app work, go to **Organization settings > Roles** and, if you see **Add previous Claude Science app work**, turn it on in the [custom roles](https://support.claude.com/en/articles/13930452-manage-custom-roles-on-enterprise-plans) that need it.
> 5. To let members [save their own API keys](/docs/claude-science-in-claude/connectors-and-skills#save-an-api-key-for-a-site) for sites that plugins list, turn on **API keys for plugins** in **Organization settings > Capabilities**. Saved keys work only for code that runs in the cloud.

> [accordion] What if I don't turn it on, or it isn't available for my organization yet?
>
> After access to the Claude Science app ends, members can use Claude Science once it's available for your organization and you turn it on. Their app work stays where it is, but they can't use the app to access it.
>
> We're adding support for more organizations. To check yours, go to [**Organization settings > Claude Science**](https://claude.ai/admin-settings/claude-science).
>
> * **If you're waiting for access:** We'll email you when you can turn it on. In the meantime, members may be able to add their app work to Claude if **Allow members to add previous Claude Science app work** is on.
> * **If your data and compliance configuration isn't supported yet:** As an Owner or Primary Owner, go to **Organization settings > Claude Science**. If **Allow members to add previous Claude Science app work** is available, you can turn it on so members can add their work to Claude. If you use custom roles, also turn on **Add previous Claude Science app work** in **Organization settings > Roles**. If it's unavailable or you leave it off, ask members to keep their own copies of the files and chats they need. See how to [copy files](#how-do-i-get-my-files-without-the-app) and [read chats](#how-do-i-read-my-chats-without-the-app) without the standalone app.
> * **If your organization has HIPAA compliance enabled:** Members can't add work after March 31, 2027.

> [accordion] What changes for members in the app?
>
> * Access to the standalone app ended on December 16, 2026 (January 8, 2027 for Enterprise). Point members to [Get your work after app access ends](#get-your-work-after-app-access-ends).
> * Members can use Claude Science once it's available for your organization and you turn it on.

> [accordion] How do members move their app work, and can I prevent it?
>
> Members choose which work to add at [claude.ai/move-claude-science](https://claude.ai/move-claude-science), from the computer where they used the app. "What comes over, and what doesn't?" lists what's included. They can include work they did in another organization or account (like an individual plan they used before your team's plan) if it is stored on their computer. Some organizations' work can't be added to another. Members can send you their list of allowed websites to add for your organization.
>
> To prevent members from adding work to your organization, turn off **Allow members to add previous Claude Science app work**. Members' work stays where it is, and they can add it later if you turn the setting on. Organizations with HIPAA compliance enabled can't add work after March 31, 2027. Ask members to keep their own copies of what they need. See how to [copy files](#how-do-i-get-my-files-without-the-app) and [read chats](#how-do-i-read-my-chats-without-the-app) without the standalone app.
>
> This setting doesn't stop members from adding your organization's work to another organization or account they use. That copy follows the other organization's or account's settings.
>
> * **If your data and compliance configuration isn't supported yet:** If the setting is available, it's off until you turn it on.
> * **If your organization has HIPAA or FERPA compliance enabled, customer-managed encryption keys (CMEK), or zero data retention for Claude Code:** **Set up** doesn't turn this setting on for you. To let members add their work, turn it on yourself in [**Organization settings > Claude Science**](https://claude.ai/admin-settings/claude-science).
> * **Other Team organizations:** The setting is on, unless you turned off the app's setting, "Allow members to access Claude Science work previously saved on their computer." Either way, it starts on when you first go through **Set up**, so turn it off there if you don't want it.
> * **Other Enterprise organizations:** Until you first go through **Set up**, this setting matches what you chose in the app, or is off if you didn't choose. In **Set up**, it's on by default, so turn it off there if you don't want it.

> [accordion] Do my organization's app settings carry over automatically?
>
> Mostly no. For most Team organizations, the app's setting for previously saved work carries over to **Allow members to add previous Claude Science app work** until you first go through **Set up**, where it starts on. Review plugins, connectors, network access, and memory when you set up Claude Science. Modal, NVIDIA BioNeMo NIM, and custom connector settings don't come over. Your organization's [package mirror](/docs/claude-science-in-claude/tools-and-environments#use-a-package-mirror) carries over to the virtual machine on members' computers, except in HIPAA organizations.
>
> Where SSH is available, your organization's **SSH** setting carries over, and members connect each machine again. **Remote Control** is a [separate setting](/docs/claude-science-in-claude/your-own-compute#team-and-enterprise-plans), so you can leave it off and still allow SSH. If you use custom roles and had the standalone app turned on, [turn on **Connect to SSH hosts**](/docs/claude-science-in-claude/your-own-compute#team-and-enterprise-plans) for every role that needs SSH, including roles that didn't have the app.

> [accordion] Which data and reporting controls apply?
>
> Work that members add is stored in your organization's Claude account. Work that isn't added stays where it is.
>
> * **Team:** Copies added to Claude are kept under our [standard data retention practices](https://privacy.claude.com/en/articles/7996866-how-long-do-you-store-my-organization-s-data).
> * **Enterprise:** Added projects and the chats inside them follow your organization's data retention settings for projects. Other items, like artifacts, skills, and memories, may follow different rules.

## For members and admins

> [accordion] Does pricing or billing change?
>
> No. Claude Science is still included in your plan, with nothing separate to buy.
>
> * **Pro, Max, and Ultra:** Usage counts toward the same limits as the rest of Claude, and usage credits work as they do today.
> * **Team:** Usage counts toward the same limits as the rest of Claude, and your organization's extra usage settings still apply.
> * **Enterprise:** Usage is billed as it is today, under your organization's existing usage and spend settings.

> [accordion] Does Life Sciences Verification Program (LSVP) access carry over?
>
> Yes, [LSVP](https://support.claude.com/en/articles/16975617) access carries over. On Team and Enterprise, your organization's approval stays in place. If your admin has assigned you one approved use case, it applies in Claude chats. If you have more than one, counting High-risk use cases, see [how to choose a use case for each chat](https://support.claude.com/en/articles/16975617). Ask your admin if you're not sure what you have. On Enterprise, access still follows the custom roles the program is assigned to.

> [accordion] I have more questions. Where do I go?
>
> Contact [Claude support](https://support.claude.com/en/articles/9015913-how-to-get-support). Members can ask their admin about organization settings. Admins can read [Turn on Claude Science](/docs/claude-science-in-claude/overview#turn-on-claude-science), and Enterprise admins can contact their Anthropic account team.