# Claude Science migration FAQ for admins
Source: https://claude.com/docs/claude-science/migration-faq-admins

Get dates for the Claude Science desktop app and see what to do if you manage it for a Team or Enterprise organization.

> [!WARNING]
>
> **The Claude Science desktop app has closed. Claude Science is now in Claude.**
>
> Access to the standalone Claude Science app ended on December 16, 2026 (January 8, 2027 for Enterprise). **Your saved work won't be deleted, but it won't move automatically.** Add it to Claude at [claude.ai/move-claude-science](https://claude.ai/move-claude-science).

For what admins and members need to know, see the [migration FAQ](/docs/claude-science/migration-faq#admin-faqs).

## Dates for the Claude Science desktop app

Access to the Claude Science desktop app ended on the date for your plan:

* **Pro, Max, Ultra, and Team plans**: December 16, 2026
* **Enterprise plans**: January 8, 2027

The app is no longer offered for download, including to install it again or on another computer.