# Monitor Claude Science usage
Source: https://claude.com/docs/claude-science/monitor-usage

Track Claude Science adoption and usage in Analytics and through the Admin API, and see what counts as Claude Science spend.

> [!NOTE]
>
> **Claude Science has moved into Claude.** The standalone Claude Science desktop app has closed, and Claude Science is now available to [turn on in Claude](/docs/claude-science-in-claude/overview#turn-on-claude-science). If you used the app before, [add your work to Claude](https://claude.ai/move-claude-science) or see the [migration FAQ](/docs/claude-science/migration-faq).

You can track Claude Science adoption in Analytics and through the Admin API. The standalone Claude Science desktop app used the same seat as the rest of claude.ai, and its usage counted the same way as Claude Code and Cowork usage (see [Plans and usage](/docs/claude-science/overview#plans-and-usage)).

Use of the [Claude Science plugin](/docs/claude-science-in-claude/overview) in Claude adds to counts of active members, sessions, and skills, while other counts, such as messages, cover only the standalone app.

Once Claude uses one of the plugin's tools or skills in a chat, the rest of that reply counts as Claude Science spend. These count as Chat or Cowork spend:

* Replies that don't use the plugin, even in the same chat
* Plugin use in organizations with restrictions such as HIPAA or customer-managed encryption keys
* Plugin use before December 18, 2026

## Analytics

Open Analytics from the user menu and select the Claude Science tab to see adoption and session metrics for this product. To see spend, or to compare active members across products, select Claude Science in the product filter on the Overview tab.

The Monitor usage link in Organization settings > Claude Science opens Analytics.

## Admin API

The Claude Enterprise Admin API (Enterprise plans only) returns Claude Science usage alongside your other products.

Per-member metrics (GET /v1/organizations/analytics/users, science_metrics object):

| Field | Description |
| - | - |
| distinct_session_count | Number of distinct Claude Science sessions. Null on aggregated rows where a distinct count can't be computed. |
| message_count | Number of messages sent in Claude Science sessions. |
| delegation_count | Number of delegations (handoffs to a specialized agent) in Claude Science sessions. |
| remote_compute_job_count | Number of remote compute jobs launched from Claude Science sessions. |
| skills_used_count | Total number of skill invocations in Claude Science sessions. |

See the Admin API reference for authentication and the full schema.